# Capabilities and Limitations

## What Claude Can Do

- **Respond in a Single Comment**: Claude operates by updating a single initial comment with progress and results
- **Answer Questions**: Analyze code and provide explanations
- **Implement Code Changes**: Make simple to moderate code changes based on requests
- **Prepare Pull Requests**: Creates commits on a branch and links back to a prefilled PR creation page
- **Perform Code Reviews**: Analyze PR changes and provide detailed feedback
- **Smart Branch Handling**:
  - When triggered on an **issue**: Always creates a new branch for the work
  - When triggered on an **open PR**: Always pushes directly to the existing PR branch
  - When triggered on a **closed PR**: Creates a new branch since the original is no longer active
- **View GitHub Actions Results**: Can access workflow runs, job logs, and test results on the PR where it's tagged when `actions: read` permission is configured (see [Additional Permissions for CI/CD Integration](./configuration.md#additional-permissions-for-cicd-integration))

## What Claude Cannot Do

The action doesn't give Claude tools for these. In [auto mode](./usage.md#permission-mode), the default, a tool call outside your allow rules can still run if the safety review passes it. For a strict list, use `--permission-mode acceptEdits`.

- **Submit PR Reviews**: Claude cannot submit formal GitHub PR reviews
- **Approve PRs**: For security reasons, Claude cannot approve pull requests
- **Push to Other Branches**: By default, Claude can only push to the branch it was set up on: a new branch for an issue or closed PR, or the branch of an open PR. For a PR from a fork, which needs [`allow_fork_prs`](./security.md#pull-requests-from-forks) set to `true`, that is a `pr-N` branch in your repository, and the fork's branch is not updated. [Keep that branch out of CI that holds secrets](./security.md#running-code-from-pull-requests)
- **Post Multiple Comments**: Claude only acts by updating its initial comment
- **Execute Commands Outside Its Context**: Claude only has access to the repository and PR/issue context it's triggered in
- **Run Bash Commands Unchecked**: A Bash command runs only if an allow rule covers it or the safety review passes it
- **Perform Branch Operations**: Claude is instructed not to merge branches, rebase, or perform other git operations beyond pushing commits

## How It Works

1. **Trigger Detection**: Listens for comments containing the trigger phrase (default: `@claude`) or issue assignment to a specific user
2. **Context Gathering**: Analyzes the PR/issue, comments, code changes
3. **Smart Responses**: Either answers questions or implements changes
4. **Branch Management**: Creates new PRs for human authors, pushes directly for Claude's own PRs
5. **Communication**: Posts updates at every step to keep you informed

This action is built on top of [`anthropics/claude-code-base-action`](https://github.com/anthropics/claude-code-base-action).
