# Cloud Providers

You can authenticate with Claude using any of these four methods:

1. Direct Anthropic API (default)
2. Amazon Bedrock with OIDC authentication
3. Google Vertex AI with OIDC authentication
4. Microsoft Foundry with OIDC authentication

For detailed setup instructions for AWS Bedrock and Google Vertex AI, see the [official documentation](https://code.claude.com/docs/en/github-actions#using-with-amazon-bedrock-and-google-cloud).

**Note**:

- Bedrock, Vertex, and Microsoft Foundry use OIDC authentication exclusively
- AWS Bedrock automatically uses cross-region inference profiles for certain models
- For cross-region inference profile models, you need to request and be granted access to the Claude models in all regions that the inference profile uses

## Model Configuration

Use provider-specific model names based on your chosen provider:

```yaml
# For direct Anthropic API (default)
- uses: anthropics/claude-code-action@v1
  with:
    anthropic_api_key: ${{ secrets.ANTHROPIC_API_KEY }}
    # ... other inputs

# For Amazon Bedrock with OIDC
- uses: anthropics/claude-code-action@v1
  with:
    use_bedrock: "true"
    claude_args: |
      --model anthropic.claude-4-0-sonnet-20250805-v1:0
    # ... other inputs

# For Google Vertex AI with OIDC
- uses: anthropics/claude-code-action@v1
  with:
    use_vertex: "true"
    claude_args: |
      --model claude-4-0-sonnet@20250805
    # ... other inputs

# For Microsoft Foundry with OIDC
- uses: anthropics/claude-code-action@v1
  with:
    use_foundry: "true"
    claude_args: |
      --model claude-sonnet-4-5
    # ... other inputs
```

## OIDC Authentication for Cloud Providers

AWS Bedrock, GCP Vertex AI, and Microsoft Foundry all support OIDC authentication.

```yaml
# For AWS Bedrock with OIDC
- name: Configure AWS Credentials (OIDC)
  uses: aws-actions/configure-aws-credentials@v4
  with:
    role-to-assume: ${{ secrets.AWS_ROLE_TO_ASSUME }}
    aws-region: us-west-2

- name: Generate GitHub App token
  id: app-token
  uses: actions/create-github-app-token@v2
  with:
    app-id: ${{ secrets.APP_ID }}
    private-key: ${{ secrets.APP_PRIVATE_KEY }}

- uses: anthropics/claude-code-action@v1
  with:
    use_bedrock: "true"
    claude_args: |
      --model anthropic.claude-4-0-sonnet-20250805-v1:0
    # ... other inputs

  permissions:
    id-token: write # Required for OIDC
```

```yaml
# For GCP Vertex AI with OIDC
- name: Authenticate to Google Cloud
  uses: google-github-actions/auth@v2
  with:
    workload_identity_provider: ${{ secrets.GCP_WORKLOAD_IDENTITY_PROVIDER }}
    service_account: ${{ secrets.GCP_SERVICE_ACCOUNT }}

- name: Generate GitHub App token
  id: app-token
  uses: actions/create-github-app-token@v2
  with:
    app-id: ${{ secrets.APP_ID }}
    private-key: ${{ secrets.APP_PRIVATE_KEY }}

- uses: anthropics/claude-code-action@v1
  with:
    use_vertex: "true"
    claude_args: |
      --model claude-4-0-sonnet@20250805
    # ... other inputs

  permissions:
    id-token: write # Required for OIDC
```

```yaml
# For Microsoft Foundry with OIDC
- name: Authenticate to Azure
  uses: azure/login@v2
  with:
    client-id: ${{ secrets.AZURE_CLIENT_ID }}
    tenant-id: ${{ secrets.AZURE_TENANT_ID }}
    subscription-id: ${{ secrets.AZURE_SUBSCRIPTION_ID }}

- name: Generate GitHub App token
  id: app-token
  uses: actions/create-github-app-token@v2
  with:
    app-id: ${{ secrets.APP_ID }}
    private-key: ${{ secrets.APP_PRIVATE_KEY }}

- uses: anthropics/claude-code-action@v1
  with:
    use_foundry: "true"
    claude_args: |
      --model claude-sonnet-4-5
    # ... other inputs
  env:
    ANTHROPIC_FOUNDRY_BASE_URL: https://my-resource.services.ai.azure.com

permissions:
  id-token: write # Required for OIDC
```

## Microsoft Foundry Setup

For detailed setup instructions for Microsoft Foundry, see the [official documentation](https://docs.anthropic.com/en/docs/claude-code/microsoft-foundry).
