# Custom Automations

These examples show how to configure Claude to act automatically based on GitHub events. When you provide a `prompt` input, the action automatically runs in agent mode without requiring manual @mentions. Without a `prompt`, it runs in interactive mode, responding to @claude mentions.

## Mode Detection & Tracking Comments

The action automatically detects which mode to use based on your configuration:

- **Interactive Mode** (no `prompt` input): Responds to @claude mentions, creates tracking comments with progress indicators
- **Automation Mode** (with `prompt` input): Executes immediately, **does not create tracking comments**

> **Note**: In v1, automation mode intentionally does not create tracking comments by default to reduce noise in automated workflows. If you need progress tracking, use the `track_progress: true` input parameter.

## Supported GitHub Events

This action supports the following GitHub events ([learn more GitHub event triggers](https://docs.github.com/en/actions/writing-workflows/choosing-when-your-workflow-runs/events-that-trigger-workflows)):

- `pull_request` or `pull_request_target` - When PRs are opened or synchronized
- `issue_comment` - When comments are created on issues or PRs
- `pull_request_comment` - When comments are made on PR diffs
- `issues` - When issues are opened or assigned
- `pull_request_review` - When PR reviews are submitted
- `pull_request_review_comment` - When comments are made on PR reviews
- `repository_dispatch` - Custom events triggered via API
- `workflow_dispatch` - Manual workflow triggers (coming soon)

## Automated Documentation Updates

Automatically update documentation when specific files change (see [`examples/pr-review-filtered-paths.yml`](../examples/pr-review-filtered-paths.yml)):

```yaml
on:
  pull_request:
    paths:
      - "src/api/**/*.ts"

steps:
  - uses: anthropics/claude-code-action@v1
    with:
      prompt: |
        Update the API documentation in README.md to reflect
        the changes made to the API endpoints in this PR.
      anthropic_api_key: ${{ secrets.ANTHROPIC_API_KEY }}
```

When API files are modified, the action automatically detects that a `prompt` is provided and runs in agent mode. Claude updates your README with the latest endpoint documentation and pushes the changes back to the PR, keeping your docs in sync with your code.

## Author-Specific Code Reviews

Automatically review PRs from specific authors or external contributors (see [`examples/pr-review-filtered-authors.yml`](../examples/pr-review-filtered-authors.yml)):

```yaml
on:
  pull_request:
    types: [opened, synchronize]

jobs:
  review-by-author:
    if: |
      github.event.pull_request.user.login == 'developer1' ||
      github.event.pull_request.user.login == 'external-contributor'
    steps:
      - uses: anthropics/claude-code-action@v1
        with:
          prompt: |
            Please provide a thorough review of this pull request.
            Pay extra attention to coding standards, security practices,
            and test coverage since this is from an external contributor.
          anthropic_api_key: ${{ secrets.ANTHROPIC_API_KEY }}
```

The action skips pull requests from forks unless [`allow_fork_prs`](./security.md#pull-requests-from-forks) is `true`.

Perfect for automatically reviewing PRs from new team members, external contributors, or specific developers who need extra guidance. The action automatically runs in agent mode when a `prompt` is provided.

## Custom Prompt Templates

Use the `prompt` input with GitHub context variables for dynamic automation:

```yaml
- uses: anthropics/claude-code-action@v1
  with:
    prompt: |
      Analyze PR #${{ github.event.pull_request.number }} in ${{ github.repository }} for security vulnerabilities.

      Focus on:
      - SQL injection risks
      - XSS vulnerabilities
      - Authentication bypasses
      - Exposed secrets or credentials

      Provide severity ratings (Critical/High/Medium/Low) for any issues found.
    anthropic_api_key: ${{ secrets.ANTHROPIC_API_KEY }}
```

You can access any GitHub context variable using the standard GitHub Actions syntax:

- `${{ github.repository }}` - The repository name
- `${{ github.event.pull_request.number }}` - PR number
- `${{ github.event.issue.number }}` - Issue number
- `${{ github.event.pull_request.title }}` - PR title
- `${{ github.event.pull_request.body }}` - PR description
- `${{ github.event.comment.body }}` - Comment text
- `${{ github.actor }}` - User who triggered the workflow
- `${{ github.base_ref }}` - Base branch for PRs
- `${{ github.head_ref }}` - Head branch for PRs

Titles, descriptions, comments and branch names can come from people without write access. Prefer to pass only numbers, and let Claude read the rest with its tools, especially in a public repository.

## Advanced Configuration with claude_args

For more control over Claude's behavior, use the `claude_args` input to pass CLI arguments directly:

```yaml
- uses: anthropics/claude-code-action@v1
  with:
    prompt: "Review this PR for performance issues"
    claude_args: |
      --max-turns 15
      --model claude-4-0-sonnet-20250805
      --allowedTools Edit,Read,Write,Bash
      --system-prompt "You are a performance optimization expert. Focus on identifying bottlenecks and suggesting improvements."
    anthropic_api_key: ${{ secrets.ANTHROPIC_API_KEY }}
```

This provides full access to Claude Code CLI capabilities while maintaining the simplified action interface.
