# Frequently Asked Questions (FAQ)

This FAQ addresses common questions and gotchas when using the Claude Code GitHub Action.

## Triggering and Authentication

### Why doesn't tagging @claude from my automated workflow work?

The `github-actions` user cannot trigger subsequent GitHub Actions workflows. This is a GitHub security feature to prevent infinite loops. To make this work, you need to use a Personal Access Token (PAT) instead, which will act as a regular user, or use a separate app token of your own. When posting a comment on an issue or PR from your workflow, use your PAT instead of the `GITHUB_TOKEN` generated in your workflow.

### Why does Claude say I don't have permission to trigger it?

Only users with **write permissions** to the repository can trigger Claude. This is a security feature to prevent unauthorized use. Make sure the user commenting has at least write access to the repository.

### Why can't I assign @claude to an issue on my repository?

If you're in a public repository, you should be able to assign to Claude without issue. If it's a private organization repository, you can only assign to users in your own organization, which Claude isn't. In this case, you'll need to make a custom user in that case.

### Why am I getting OIDC authentication errors?

If you're using the default GitHub App authentication, you must add the `id-token: write` permission to your workflow:

```yaml
permissions:
  contents: read
  id-token: write # Required for OIDC authentication
```

The OIDC token is required in order for the Claude GitHub app to function. If you wish to not use the GitHub app, you can instead provide a `github_token` input to the action for Claude to operate with. See the [Claude Code permissions documentation][perms] for more.

### Why am I getting '403 Resource not accessible by integration' errors?

This error occurs when the action tries to fetch the authenticated user information using a GitHub App installation token. GitHub App tokens have limited access and cannot access the `/user` endpoint, which causes this 403 error.

**Solution**: The action now includes `bot_id` and `bot_name` inputs that default to Claude's bot credentials. This avoids the need to fetch user information from the API.

For the default claude[bot]:

```yaml
- uses: anthropics/claude-code-action@v1
  with:
    anthropic_api_key: ${{ secrets.ANTHROPIC_API_KEY }}
    # bot_id and bot_name have sensible defaults, no need to specify
```

For custom bots, specify both:

```yaml
- uses: anthropics/claude-code-action@v1
  with:
    anthropic_api_key: ${{ secrets.ANTHROPIC_API_KEY }}
    bot_id: "12345678" # Your bot's GitHub user ID
    bot_name: "my-bot" # Your bot's username
```

This issue typically only affects agent/automation mode workflows. Interactive workflows (with @claude mentions) don't encounter this issue as they use the comment author's information.

## Claude's Capabilities and Limitations

### Why won't Claude update workflow files when I ask it to?

The GitHub App for Claude doesn't have workflow write access for security reasons. This prevents Claude from modifying CI/CD configurations that could potentially create unintended consequences. This is something we may reconsider in the future.

### Why won't Claude rebase my branch?

Claude only creates and pushes commits. It does not merge branches, rebase, force push, or perform other destructive git operations. Specifically, Claude is configured to:

- Never push to branches other than where it was invoked (either its own branch or the PR branch)
- Never force push or perform destructive operations

This restriction is enforced in Claude's system prompt, so it applies even if you grant the underlying git tools (for example `--allowedTools "Bash(git rebase:*)"`). In that case Claude will still decline rebase requests and explain the limitation rather than running the command.

If you need to rebase, do it yourself locally — or with the Claude Code CLI outside of this action — and push the result.

### Why won't Claude create a pull request?

Claude doesn't create PRs by default. Instead, it pushes commits to a branch and provides a link to a pre-filled PR submission page. This approach ensures your repository's branch protection rules are still adhered to and gives you final control over PR creation.

### Can Claude see my GitHub Actions CI results?

Yes! Claude can access GitHub Actions workflow runs, job logs, and test results on the PR where it's tagged. To enable this:

1. Add `actions: read` permission to your workflow:

   ```yaml
   permissions:
     contents: write
     pull-requests: write
     issues: write
     actions: read
   ```

2. Configure the action with additional permissions:
   ```yaml
   - uses: anthropics/claude-code-action@v1
     with:
       additional_permissions: |
         actions: read
   ```

Claude will then be able to analyze CI failures and help debug workflow issues. For running tests locally before commits, you can still instruct Claude to do so in your request, except on pull requests whose author does not have write access. For pull requests from forks, which need `allow_fork_prs: "true"`, see [Security](./security.md#running-code-from-pull-requests) for another way to get test results.

### Why does Claude only update one comment instead of creating new ones?

Claude is configured to update a single comment to avoid cluttering PR/issue discussions. All of Claude's responses, including progress updates and final results, will appear in the same comment with checkboxes showing task progress.

## Branch and Commit Behavior

### Why did Claude create a new branch when commenting on a closed PR?

Claude's branch behavior depends on the context:

- **Open PRs**: Pushes directly to the existing PR branch
- **Closed/Merged PRs**: Creates a new branch (cannot push to closed PR branches)
- **Issues**: Always creates a new branch with a timestamp

### Why are my commits shallow/missing history?

For performance, Claude uses shallow clones:

- PRs: `--depth=20` (last 20 commits)
- New branches: `--depth=1` (single commit)

If you need full history, you can configure this in your workflow before calling Claude in the `actions/checkout` step.

```
- uses: actions/checkout@v6
  depth: 0 # will fetch full repo history
```

## Configuration and Tools

### How does automatic mode detection work?

The action intelligently detects whether to run in interactive mode or automation mode:

- **With `prompt` input**: Runs in automation mode - executes immediately without waiting for @claude mentions
- **Without `prompt` input**: Runs in interactive mode - waits for @claude mentions in comments

This automatic detection eliminates the need to manually configure modes.

Example:

```yaml
# Automation mode - runs automatically
prompt: "Review this PR for security vulnerabilities"
# Interactive mode - waits for @claude mention
# (no prompt provided)
```

### What happened to `direct_prompt` and `custom_instructions`?

**These inputs are deprecated in v1.0:**

- **`direct_prompt`** → Use `prompt` instead
- **`custom_instructions`** → Use `claude_args` with `--append-system-prompt` (appends to the default system prompt, matching v0 behavior; `--system-prompt` replaces it entirely)

Migration examples:

```yaml
# Old (v0.x)
direct_prompt: "Review this PR"
custom_instructions: "Focus on security"

# New (v1.0)
prompt: "Review this PR"
claude_args: |
  --append-system-prompt "Focus on security"
```

### Why doesn't Claude execute my bash commands?

In [auto mode](./usage.md#permission-mode), the default, a safety review decides any Bash command that no allow rule covers, and it can block yours. With `--permission-mode acceptEdits` or `default`, most Bash commands are denied unless allowed. To allow individual bash commands using `claude_args`:

```yaml
claude_args: |
  --allowedTools "Bash(npm:*),Bash(git:*)"  # Allows npm and git commands without asking
```

### Can Claude work across multiple repositories?

No, Claude's GitHub app token is sandboxed to the current repository only. It cannot push to any other repositories. It can, however, read public repositories, but to get access to this, you must configure it with tools to do so.

### Why aren't comments posted as claude[bot]?

Comments appear as claude[bot] when the action uses its built-in authentication. However, if you provide a `github_token` in your workflow, the action will use that token's authentication instead, causing comments to appear under a different username.

**Solution**: Remove `github_token` from your workflow file unless you're using a custom GitHub App.

**Note**: The `use_sticky_comment` feature only works with claude[bot] authentication. If you're using a custom `github_token`, sticky comments won't update properly since they expect the claude[bot] username.

## MCP Servers and Extended Functionality

### What MCP servers are available by default?

Claude Code Action automatically configures two MCP servers:

1. **GitHub MCP server**: For GitHub API operations
2. **File operations server**: For advanced file manipulation

However, tools from these servers still need to be explicitly allowed via `claude_args` with `--allowedTools`.

## Troubleshooting

### How can I debug what Claude is doing?

Check the GitHub Action log for Claude's run for the full execution trace.

### Why can't I trigger Claude with `@claude-mention` or `claude!`?

The trigger uses word boundaries, so `@claude` must be a complete word. Variations like `@claude-bot`, `@claude!`, or `claude@mention` won't work unless you customize the `trigger_phrase`.

### How can I use custom executables in specialized environments?

For specialized environments like Nix, NixOS, or custom container setups where you need to provide your own executables:

**Using a custom Claude Code executable:**

```yaml
- uses: anthropics/claude-code-action@v1
  with:
    anthropic_api_key: ${{ secrets.ANTHROPIC_API_KEY }}
    path_to_claude_code_executable: "/path/to/custom/claude"
    # ... other inputs
```

**Using a custom Bun executable:**

```yaml
- uses: anthropics/claude-code-action@v1
  with:
    anthropic_api_key: ${{ secrets.ANTHROPIC_API_KEY }}
    path_to_bun_executable: "/path/to/custom/bun"
    # ... other inputs
```

**Common use cases:**

- Nix/NixOS environments where packages are managed differently
- Docker containers with pre-installed executables
- Custom build environments with specific version requirements
- Debugging specific issues with particular versions

**Important notes:**

- Using an older Claude Code version may cause problems if the action uses newer features
- Using an incompatible Bun version may cause runtime errors
- The action will skip automatic installation when custom paths are provided
- Ensure the custom executables are available in your GitHub Actions environment

## Best Practices

1. **Always specify permissions explicitly** in your workflow file
2. **Use GitHub Secrets** for API keys - never hardcode them
3. **Be specific with tool permissions** - only enable what's necessary via `claude_args`
4. **Test in a separate branch** before using on important PRs
5. **Monitor Claude's token usage** to avoid hitting API limits
6. **Review Claude's changes** carefully before merging

## Getting Help

If you encounter issues not covered here:

1. Check the [GitHub Issues](https://github.com/anthropics/claude-code-action/issues)
2. Review the [example workflows](https://github.com/anthropics/claude-code-action#examples)

[perms]: https://docs.anthropic.com/en/docs/claude-code/settings#permissions
