# Migration Guide: v0.x to v1.0

This guide helps you migrate from Claude Code Action v0.x to v1.0. The new version introduces intelligent mode detection and simplified configuration while maintaining backward compatibility for most use cases.

## Overview of Changes

### 🎯 Key Improvements in v1.0

1. **Automatic Mode Detection** - No more manual `mode` configuration
2. **Simplified Configuration** - Unified `prompt` and `claude_args` inputs
3. **Better SDK Alignment** - Closer integration with Claude Code CLI

### ⚠️ Breaking Changes

The following inputs have been deprecated and replaced:

| Deprecated Input      | Replacement                           | Notes                                                                               |
| --------------------- | ------------------------------------- | ----------------------------------------------------------------------------------- |
| `mode`                | Auto-detected                         | Action automatically chooses based on context                                       |
| `direct_prompt`       | `prompt`                              | Direct drop-in replacement                                                          |
| `override_prompt`     | `prompt`                              | Use GitHub context variables instead                                                |
| `custom_instructions` | `claude_args: --append-system-prompt` | Appends to the default prompt (v0 behavior); `--system-prompt` replaces it entirely |
| `max_turns`           | `claude_args: --max-turns`            | Use CLI format                                                                      |
| `model`               | `claude_args: --model`                | Specify via CLI                                                                     |
| `allowed_tools`       | `claude_args: --allowedTools`         | Use CLI format                                                                      |
| `disallowed_tools`    | `claude_args: --disallowedTools`      | Use CLI format                                                                      |
| `claude_env`          | `settings` with env object            | Use settings JSON                                                                   |
| `mcp_config`          | `claude_args: --mcp-config`           | Pass MCP config via CLI arguments                                                   |
| `timeout_minutes`     | Use GitHub Actions `timeout-minutes`  | Configure at job level instead of input level                                       |

## Migration Examples

### Basic Interactive Workflow (@claude mentions)

**Before (v0.x):**

```yaml
- uses: anthropics/claude-code-action@beta
  with:
    mode: "tag"
    anthropic_api_key: ${{ secrets.ANTHROPIC_API_KEY }}
    custom_instructions: "Follow our coding standards"
    max_turns: "10"
    allowed_tools: "Edit,Read,Write"
```

**After (v1.0):**

```yaml
- uses: anthropics/claude-code-action@v1
  with:
    anthropic_api_key: ${{ secrets.ANTHROPIC_API_KEY }}
    claude_args: |
      --max-turns 10
      --append-system-prompt "Follow our coding standards"
      --allowedTools Edit,Read,Write
```

### Automation Workflow

**Before (v0.x):**

```yaml
- uses: anthropics/claude-code-action@beta
  with:
    mode: "agent"
    direct_prompt: "Review this PR for security issues"
    anthropic_api_key: ${{ secrets.ANTHROPIC_API_KEY }}
    model: "claude-3-5-sonnet-20241022"
    allowed_tools: "Edit,Read,Write"
```

**After (v1.0):**

```yaml
- uses: anthropics/claude-code-action@v1
  with:
    prompt: |
      REPO: ${{ github.repository }}
      PR NUMBER: ${{ github.event.pull_request.number }}

      Review this PR for security issues
    anthropic_api_key: ${{ secrets.ANTHROPIC_API_KEY }}
    claude_args: |
      --model claude-4-0-sonnet-20250805
      --allowedTools Edit,Read,Write
```

> **⚠️ Important**: For PR reviews, always include the repository and PR context in your prompt. This ensures Claude knows which PR to review.

### Automation with Progress Tracking (New in v1.0)

**Missing the tracking comments from v0.x agent mode?** The new `track_progress` input brings them back!

In v1.0, automation mode (with `prompt` input) doesn't create tracking comments by default to reduce noise. However, if you need progress visibility, you can use the `track_progress` feature:

**Before (v0.x with tracking):**

```yaml
- uses: anthropics/claude-code-action@beta
  with:
    mode: "agent"
    direct_prompt: "Review this PR for security issues"
    anthropic_api_key: ${{ secrets.ANTHROPIC_API_KEY }}
```

**After (v1.0 with tracking):**

```yaml
- uses: anthropics/claude-code-action@v1
  with:
    track_progress: true # Forces tag mode with tracking comments
    prompt: |
      REPO: ${{ github.repository }}
      PR NUMBER: ${{ github.event.pull_request.number }}

      Review this PR for security issues
    anthropic_api_key: ${{ secrets.ANTHROPIC_API_KEY }}
```

#### Benefits of `track_progress`

1. **Preserves GitHub Context**: Automatically includes all PR/issue details, comments, and attachments
2. **Brings Back Tracking Comments**: Creates progress indicators just like v0.x agent mode
3. **Works with Custom Prompts**: Your `prompt` is injected as custom instructions while maintaining context

#### Supported Events for `track_progress`

The `track_progress` input only works with these GitHub events:

**Pull Request Events:**

- `opened` - New PR created
- `synchronize` - PR updated with new commits
- `ready_for_review` - Draft PR marked as ready
- `reopened` - Previously closed PR reopened

**Issue Events:**

- `opened` - New issue created
- `edited` - Issue title or body modified
- `labeled` - Label added to issue
- `assigned` - Issue assigned to user

> **Note**: On `labeled` and `assigned` issue events with `track_progress` and a `prompt`, the label must match `label_trigger` (default `claude`), and the assignee must match `assignee_trigger` if you set one. To use another label, set `label_trigger` to it. To filter labels in your workflow's `if:`, set `label_trigger: ""`, which accepts any label when a `prompt` is set.

> **Note**: Using `track_progress: true` with unsupported events will cause an error.

### Custom Template with Variables

**Before (v0.x):**

```yaml
- uses: anthropics/claude-code-action@beta
  with:
    override_prompt: |
      Analyze PR #$PR_NUMBER in $REPOSITORY
      Changed files: $CHANGED_FILES
      Focus on security vulnerabilities
```

**After (v1.0):**

```yaml
- uses: anthropics/claude-code-action@v1
  with:
    prompt: |
      REPO: ${{ github.repository }}
      PR NUMBER: ${{ github.event.pull_request.number }}

      Analyze this pull request focusing on security vulnerabilities in the changed files.

      Note: The PR branch is already checked out in the current working directory.
```

> **💡 Tip**: While you can access GitHub context variables in your prompt, it's recommended to use the standard `REPO:` and `PR NUMBER:` format for consistency.

### Environment Variables

**Before (v0.x):**

```yaml
- uses: anthropics/claude-code-action@beta
  with:
    claude_env: |
      NODE_ENV: test
      CI: true
```

**After (v1.0):**

```yaml
- uses: anthropics/claude-code-action@v1
  with:
    settings: |
      {
        "env": {
          "NODE_ENV": "test",
          "CI": "true"
        }
      }
```

### Timeout Configuration

**Before (v0.x):**

```yaml
- uses: anthropics/claude-code-action@beta
  with:
    timeout_minutes: 30
    anthropic_api_key: ${{ secrets.ANTHROPIC_API_KEY }}
```

**After (v1.0):**

```yaml
jobs:
  claude-task:
    runs-on: ubuntu-latest
    timeout-minutes: 30 # Moved to job level
    steps:
      - uses: anthropics/claude-code-action@v1
        with:
          anthropic_api_key: ${{ secrets.ANTHROPIC_API_KEY }}
```

## How Mode Detection Works

The action now automatically detects the appropriate mode:

1. **If `prompt` is provided** → Runs in **automation mode**

   - Executes immediately without waiting for @claude mentions
   - Perfect for scheduled tasks, PR automation, etc.

2. **If no `prompt` but @claude is mentioned** → Runs in **interactive mode**

   - Waits for and responds to @claude mentions
   - Creates tracking comments with progress

3. **If neither** → No action is taken

## Advanced Configuration with claude_args

The `claude_args` input provides direct access to Claude Code CLI arguments:

```yaml
claude_args: |
  --max-turns 15
  --model claude-4-0-sonnet-20250805
  --allowedTools Edit,Read,Write,Bash
  --disallowedTools WebSearch
  --system-prompt "You are a senior engineer focused on code quality"
  --mcp-config '{"mcpServers": {"custom": {"command": "npx", "args": ["-y", "@example/server"]}}}'
```

### Common claude_args Options

| Option                   | Description                                                               | Example                                                |
| ------------------------ | ------------------------------------------------------------------------- | ------------------------------------------------------ |
| `--max-turns`            | Limit conversation turns                                                  | `--max-turns 10`                                       |
| `--model`                | Specify Claude model                                                      | `--model claude-4-0-sonnet-20250805`                   |
| `--allowedTools`         | Enable specific tools                                                     | `--allowedTools Edit,Read,Write`                       |
| `--disallowedTools`      | Disable specific tools                                                    | `--disallowedTools WebSearch`                          |
| `--system-prompt`        | Replace the entire default system prompt                                  | `--system-prompt "Focus on security"`                  |
| `--append-system-prompt` | Append to the default system prompt (keeps Claude Code's built-in prompt) | `--append-system-prompt "Follow our coding standards"` |
| `--mcp-config`           | Add MCP server config                                                     | `--mcp-config '{"mcpServers": {...}}'`                 |

## Provider-Specific Updates

### AWS Bedrock

```yaml
- uses: anthropics/claude-code-action@v1
  with:
    use_bedrock: "true"
    claude_args: |
      --model anthropic.claude-4-0-sonnet-20250805-v1:0
```

### Google Vertex AI

```yaml
- uses: anthropics/claude-code-action@v1
  with:
    use_vertex: "true"
    claude_args: |
      --model claude-4-0-sonnet@20250805
```

## MCP Configuration Migration

### Adding Custom MCP Servers

**Before (v0.x):**

```yaml
- uses: anthropics/claude-code-action@beta
  with:
    mcp_config: |
      {
        "mcpServers": {
          "custom-server": {
            "command": "npx",
            "args": ["-y", "@example/server"]
          }
        }
      }
```

**After (v1.0):**

```yaml
- uses: anthropics/claude-code-action@v1
  with:
    claude_args: |
      --mcp-config '{"mcpServers": {"custom-server": {"command": "npx", "args": ["-y", "@example/server"]}}}'
```

You can also pass MCP configuration from a file:

```yaml
- uses: anthropics/claude-code-action@v1
  with:
    claude_args: |
      --mcp-config /path/to/mcp-config.json
```

## Step-by-Step Migration Checklist

- [ ] Update action version from `@beta` to `@v1`
- [ ] Remove `mode` input (auto-detected now)
- [ ] Replace `direct_prompt` with `prompt`
- [ ] Replace `override_prompt` with `prompt` using GitHub context
- [ ] Move `custom_instructions` to `claude_args` with `--append-system-prompt`
- [ ] Convert `max_turns` to `claude_args` with `--max-turns`
- [ ] Convert `model` to `claude_args` with `--model`
- [ ] Convert `allowed_tools` to `claude_args` with `--allowedTools`
- [ ] Convert `disallowed_tools` to `claude_args` with `--disallowedTools`
- [ ] Move `claude_env` to `settings` JSON format
- [ ] Move `mcp_config` to `claude_args` with `--mcp-config`
- [ ] Replace `timeout_minutes` with GitHub Actions `timeout-minutes` at job level
- [ ] **Optional**: Add `track_progress: true` if you need tracking comments in automation mode
- [ ] Test workflow in a non-production environment

## Getting Help

If you encounter issues during migration:

1. Check the [FAQ](./faq.md) for common questions
2. Review [example workflows](../examples/) for reference
3. Open an [issue](https://github.com/anthropics/claude-code-action/issues) for support

## Version Compatibility

- **v0.x workflows** will continue to work but with deprecation warnings
- **v1.0** is the recommended version for all new workflows
- Future versions may remove deprecated inputs entirely
