# Setup Guide

## Manual Setup (Direct API)

**Requirements**: You must be a repository admin to complete these steps.

1. Install the Claude GitHub app to your repository: https://github.com/apps/claude
2. Add authentication to your repository secrets ([Learn how to use secrets in GitHub Actions](https://docs.github.com/en/actions/security-for-github-actions/security-guides/using-secrets-in-github-actions)):
   - Either `ANTHROPIC_API_KEY` for API key authentication
   - Or `CLAUDE_CODE_OAUTH_TOKEN` for OAuth token authentication (Pro and Max users can generate this by running `claude setup-token` locally)
3. Copy the workflow file from [`examples/claude.yml`](../examples/claude.yml) into your repository's `.github/workflows/`

> Don't want to store a static API key at all? See [Workload Identity Federation](#workload-identity-federation) below.

## Workload Identity Federation

Workload Identity Federation (WIF) lets the action authenticate to the Claude API by exchanging the workflow's GitHub Actions OIDC token for a short-lived Anthropic access token — no `ANTHROPIC_API_KEY` secret to create, store, or rotate.

### One-time setup in the Claude Console

You need admin access to your Anthropic organization (Console → **Settings → Workload identity**):

1. **Register an issuer** for GitHub Actions with issuer URL `https://token.actions.githubusercontent.com` (JWKS source: `discovery`).
2. **Create a service account** (Settings → Service accounts) and add it to the workspace it should act in. Note the `svac_...` ID.
3. **Create a federation rule** targeting that service account, matched to your repository's OIDC claims (for example a subject prefix of `repo:your-org/your-repo:`). Note the `fdrl_...` rule ID.

See the [Workload Identity Federation documentation](https://platform.claude.com/docs/en/manage-claude/workload-identity-federation) for full details.

### Workflow configuration

```yaml
jobs:
  claude-response:
    runs-on: ubuntu-latest
    permissions:
      contents: write
      pull-requests: write
      issues: write
      id-token: write # required: used to fetch the GitHub OIDC token
    steps:
      - uses: anthropics/claude-code-action@v1
        with:
          anthropic_federation_rule_id: fdrl_xxxxxxxxxxxx
          anthropic_organization_id: 00000000-0000-0000-0000-000000000000
          anthropic_service_account_id: svac_xxxxxxxxxxxx
          # Optional when the federation rule targets a single workspace:
          anthropic_workspace_id: wrkspc_xxxxxxxxxxxx
```

These values are identifiers, not credentials, so they can live directly in the workflow file (or in repository variables).

Notes:

- The workflow must grant `id-token: write` permission so the action can fetch a GitHub OIDC token. The default GitHub App authentication path already requires this permission.
- Do not set `anthropic_api_key` or `claude_code_oauth_token` alongside the federation inputs — a static credential takes precedence and federation will not be used.
- The GitHub OIDC token is requested with audience `https://api.anthropic.com` by default, so set the federation rule's expected audience to that value (or leave the rule's audience unmatched). Use `anthropic_oidc_audience` only if your rule expects a different audience.
- Inline comment classification (`classify_inline_comments`) currently requires `anthropic_api_key`; with federation it is skipped and unconfirmed inline comments are posted directly.

## Using a Custom GitHub App

If you prefer not to install the official Claude app, you can create your own GitHub App to use with this action. This gives you complete control over permissions and access.

**When you may want to use a custom GitHub App:**

- You need more restrictive permissions than the official app
- Organization policies prevent installing third-party apps
- You're using AWS Bedrock or Google Vertex AI

### Option 1: Quick Setup with App Manifest (Recommended)

The fastest way to create a custom GitHub App is using our pre-configured manifest. This ensures all permissions are correctly set up with a single click.

**Steps:**

1. **Create the app:**

   **🚀 [Download the Quick Setup Tool](./create-app.html)** (Right-click → "Save Link As" or "Download Linked File")

   After downloading, open `create-app.html` in your web browser:

   - **For Personal Accounts:** Click the "Create App for Personal Account" button
   - **For Organizations:** Enter your organization name and click "Create App for Organization"

   The tool will automatically configure all required permissions and submit the manifest.

   Alternatively, you can use the manifest file directly:

   - Use the [`github-app-manifest.json`](../github-app-manifest.json) file from this repository
   - Visit https://github.com/settings/apps/new (for personal) or your organization's app settings
   - Look for the "Create from manifest" option and paste the JSON content

2. **Complete the creation flow:**

   - GitHub will show you a preview of the app configuration
   - Confirm the app name (you can customize it)
   - Click "Create GitHub App"
   - The app will be created with all required permissions automatically configured

3. **Generate and download a private key:**

   - After creating the app, you'll be redirected to the app settings
   - Scroll down to "Private keys"
   - Click "Generate a private key"
   - Download the `.pem` file (keep this secure!)

4. **Continue with installation** - Skip to step 3 in the manual setup below to install the app and configure your workflow.

### Option 2: Manual Setup

If you prefer to configure the app manually or need custom permissions:

1. **Create a new GitHub App:**

   - Go to https://github.com/settings/apps (for personal apps) or your organization's settings
   - Click "New GitHub App"
   - Configure the app with these minimum permissions:
     - **Repository permissions:**
       - Contents: Read & Write
       - Issues: Read & Write
       - Pull requests: Read & Write
     - **Account permissions:** None required
   - Set "Where can this GitHub App be installed?" to your preference
   - Create the app

2. **Generate and download a private key:**

   - After creating the app, scroll down to "Private keys"
   - Click "Generate a private key"
   - Download the `.pem` file (keep this secure!)

3. **Install the app on your repository:**

   - Go to the app's settings page
   - Click "Install App"
   - Select the repositories where you want to use Claude

4. **Add the app credentials to your repository secrets:**

   - Go to your repository's Settings → Secrets and variables → Actions
   - Add these secrets:
     - `APP_ID`: Your GitHub App's ID (found in the app settings)
     - `APP_PRIVATE_KEY`: The contents of the downloaded `.pem` file

5. **Update your workflow to use the custom app:**

   ```yaml
   name: Claude with Custom App
   on:
     issue_comment:
       types: [created]
     # ... other triggers

   jobs:
     claude-response:
       runs-on: ubuntu-latest
       steps:
         # Generate a token from your custom app
         - name: Generate GitHub App token
           id: app-token
           uses: actions/create-github-app-token@v1
           with:
             app-id: ${{ secrets.APP_ID }}
             private-key: ${{ secrets.APP_PRIVATE_KEY }}

         # Use Claude with your custom app's token
         - uses: anthropics/claude-code-action@v1
           with:
             anthropic_api_key: ${{ secrets.ANTHROPIC_API_KEY }}
             github_token: ${{ steps.app-token.outputs.token }}
             # ... other configuration
   ```

**Important notes:**

- The custom app must have read/write permissions for Issues, Pull Requests, and Contents
- Your app's token will have the exact permissions you configured, nothing more

For more information on creating GitHub Apps, see the [GitHub documentation](https://docs.github.com/en/apps/creating-github-apps).

## Security Best Practices

**⚠️ IMPORTANT: Never commit API keys directly to your repository! Always use GitHub Actions secrets.**

To securely use your Anthropic API key:

1. Add your API key as a repository secret:

   - Go to your repository's Settings
   - Navigate to "Secrets and variables" → "Actions"
   - Click "New repository secret"
   - Name it `ANTHROPIC_API_KEY`
   - Paste your API key as the value

2. Reference the secret in your workflow:
   ```yaml
   anthropic_api_key: ${{ secrets.ANTHROPIC_API_KEY }}
   ```

**Never do this:**

```yaml
# ❌ WRONG - Exposes your API key
anthropic_api_key: "sk-ant-..."
```

**Always do this:**

```yaml
# ✅ CORRECT - Uses GitHub secrets
anthropic_api_key: ${{ secrets.ANTHROPIC_API_KEY }}
```

This applies to all sensitive values including API keys, access tokens, and credentials.
We also recommend that you always use short-lived tokens when possible

## Setting Up GitHub Secrets

1. Go to your repository's Settings
2. Click on "Secrets and variables" → "Actions"
3. Click "New repository secret"
4. For authentication, choose one:
   - API Key: Name: `ANTHROPIC_API_KEY`, Value: Your Anthropic API key (starting with `sk-ant-`)
   - OAuth Token: Name: `CLAUDE_CODE_OAUTH_TOKEN`, Value: Your Claude Code OAuth token (Pro and Max users can generate this by running `claude setup-token` locally)
5. Click "Add secret"

### Best Practices for Authentication

1. ✅ Always use `${{ secrets.ANTHROPIC_API_KEY }}` or `${{ secrets.CLAUDE_CODE_OAUTH_TOKEN }}` in workflows
2. ✅ Never commit API keys or tokens to version control
3. ✅ Regularly rotate your API keys and tokens
4. ✅ Use environment secrets for organization-wide access
5. ❌ Never share API keys or tokens in pull requests or issues
6. ❌ Avoid logging workflow variables that might contain keys
