# Solutions & Use Cases

This guide provides complete, ready-to-use solutions for common automation scenarios with Claude Code Action. Each solution includes working examples, configuration details, and expected outcomes.

## 📋 Table of Contents

- [Automatic PR Code Review](#automatic-pr-code-review)
- [Review Only Specific File Paths](#review-only-specific-file-paths)
- [Review PRs from External Contributors](#review-prs-from-external-contributors)
- [Custom PR Review Checklist](#custom-pr-review-checklist)
- [Scheduled Repository Maintenance](#scheduled-repository-maintenance)
- [Issue Auto-Triage and Labeling](#issue-auto-triage-and-labeling)
- [Documentation Sync on API Changes](#documentation-sync-on-api-changes)
- [Security-Focused PR Reviews](#security-focused-pr-reviews)

---

## Automatic PR Code Review

> The action skips pull requests from forks unless [`allow_fork_prs`](./security.md#pull-requests-from-forks) is `true`.

**When to use:** Automatically review every PR opened or updated in your repository.

### Basic Example (No Tracking)

```yaml
name: Claude Auto Review
on:
  pull_request:
    types: [opened, synchronize]

jobs:
  review:
    runs-on: ubuntu-latest
    permissions:
      contents: read
      pull-requests: write
      id-token: write
    steps:
      - uses: actions/checkout@v6
        with:
          fetch-depth: 1

      - uses: anthropics/claude-code-action@v1
        with:
          anthropic_api_key: ${{ secrets.ANTHROPIC_API_KEY }}
          prompt: |
            REPO: ${{ github.repository }}
            PR NUMBER: ${{ github.event.pull_request.number }}

            Please review this pull request with a focus on:
            - Code quality and best practices
            - Potential bugs or issues
            - Security implications
            - Performance considerations

            Note: The PR branch is already checked out in the current working directory.

            Use `gh pr comment` for top-level feedback.
            Use `mcp__github_inline_comment__create_inline_comment` (with `confirmed: true`) to highlight specific code issues.
            Only post GitHub comments - don't submit review text as messages.

          claude_args: |
            --allowedTools "mcp__github_inline_comment__create_inline_comment,Bash(gh pr comment:*),Bash(gh pr diff:*),Bash(gh pr view:*)"
```

**Key Configuration:**

- Triggers on `opened` and `synchronize` (new commits)
- Always include `REPO` and `PR NUMBER` for context
- Specify tools for commenting and reviewing
- PR branch is pre-checked out

**Expected Output:** Claude posts review comments directly to the PR with inline annotations where appropriate.

### Enhanced Example (With Progress Tracking)

Want visual progress tracking for PR reviews? Use `track_progress: true` to get tracking comments like in v0.x:

```yaml
name: Claude Auto Review with Tracking
on:
  pull_request:
    types: [opened, synchronize, ready_for_review, reopened]

jobs:
  review:
    runs-on: ubuntu-latest
    permissions:
      contents: read
      pull-requests: write
      id-token: write
    steps:
      - uses: actions/checkout@v6
        with:
          fetch-depth: 1

      - uses: anthropics/claude-code-action@v1
        with:
          anthropic_api_key: ${{ secrets.ANTHROPIC_API_KEY }}
          track_progress: true # ✨ Enables tracking comments
          prompt: |
            REPO: ${{ github.repository }}
            PR NUMBER: ${{ github.event.pull_request.number }}

            Please review this pull request with a focus on:
            - Code quality and best practices
            - Potential bugs or issues
            - Security implications
            - Performance considerations

            Provide detailed feedback using inline comments for specific issues.

          claude_args: |
            --allowedTools "mcp__github_inline_comment__create_inline_comment,Bash(gh pr comment:*),Bash(gh pr diff:*),Bash(gh pr view:*)"
```

**Benefits of Progress Tracking:**

- **Visual Progress Indicators**: Shows "In progress" status with checkboxes
- **Preserves Full Context**: Automatically includes all PR details, comments, and attachments
- **Migration-Friendly**: Perfect for teams moving from v0.x who miss tracking comments
- **Works with Custom Prompts**: Your prompt becomes custom instructions while maintaining GitHub context

**Expected Output:**

1. Claude creates a tracking comment: "Claude Code is reviewing this pull request..."
2. Updates the comment with progress checkboxes as it works
3. Posts detailed review feedback with inline annotations
4. Updates tracking comment to "Completed" when done

---

## Review Only Specific File Paths

**When to use:** Review PRs only when specific critical files change.

**Complete Example:**

```yaml
name: Review Critical Files
on:
  pull_request:
    types: [opened, synchronize]
    paths:
      - "src/auth/**"
      - "src/api/**"
      - "config/security.yml"

jobs:
  security-review:
    runs-on: ubuntu-latest
    permissions:
      contents: read
      pull-requests: write
      id-token: write
    steps:
      - uses: actions/checkout@v6
        with:
          fetch-depth: 1

      - uses: anthropics/claude-code-action@v1
        with:
          anthropic_api_key: ${{ secrets.ANTHROPIC_API_KEY }}
          prompt: |
            REPO: ${{ github.repository }}
            PR NUMBER: ${{ github.event.pull_request.number }}

            This PR modifies critical authentication or API files.

            Please provide a security-focused review with emphasis on:
            - Authentication and authorization flows
            - Input validation and sanitization
            - SQL injection or XSS vulnerabilities
            - API security best practices

            Note: The PR branch is already checked out.

            Post detailed security findings as PR comments.

          claude_args: |
            --allowedTools "mcp__github_inline_comment__create_inline_comment,Bash(gh pr comment:*)"
```

**Key Configuration:**

- `paths:` filter triggers only for specific file changes
- Custom prompt emphasizes security for sensitive areas
- Useful for compliance or security reviews

**Expected Output:** Security-focused review when critical files are modified.

---

## Review PRs from External Contributors

**When to use:** Apply stricter review criteria for external or new contributors.

> As written, this doesn't run Claude on pull requests from forks, which is where first-time contributors' pull requests come from. See [Security](./security.md#pull-requests-from-forks) before you allow them.

**Complete Example:**

```yaml
name: External Contributor Review
on:
  pull_request:
    types: [opened, synchronize]

jobs:
  external-review:
    if: github.event.pull_request.author_association == 'FIRST_TIME_CONTRIBUTOR'
    runs-on: ubuntu-latest
    permissions:
      contents: read
      pull-requests: write
      id-token: write
    steps:
      - uses: actions/checkout@v6
        with:
          fetch-depth: 1

      - uses: anthropics/claude-code-action@v1
        with:
          anthropic_api_key: ${{ secrets.ANTHROPIC_API_KEY }}
          prompt: |
            REPO: ${{ github.repository }}
            PR NUMBER: ${{ github.event.pull_request.number }}
            CONTRIBUTOR: ${{ github.event.pull_request.user.login }}

            This is a first-time contribution from @${{ github.event.pull_request.user.login }}.

            Please provide a comprehensive review focusing on:
            - Compliance with project coding standards
            - Proper test coverage (unit and integration)
            - Documentation for new features
            - Potential breaking changes
            - License header requirements

            Be welcoming but thorough in your review. Use inline comments for code-specific feedback.

          claude_args: |
            --allowedTools "mcp__github_inline_comment__create_inline_comment,Bash(gh pr comment:*),Bash(gh pr view:*)"
```

**Key Configuration:**

- `if:` condition targets specific contributor types
- Includes contributor username in context
- Emphasis on onboarding and standards

**Expected Output:** Detailed review helping new contributors understand project standards.

---

## Custom PR Review Checklist

**When to use:** Enforce specific review criteria for your team's workflow.

**Complete Example:**

```yaml
name: PR Review Checklist
on:
  pull_request:
    types: [opened, synchronize]

jobs:
  checklist-review:
    runs-on: ubuntu-latest
    permissions:
      contents: read
      pull-requests: write
      id-token: write
    steps:
      - uses: actions/checkout@v6
        with:
          fetch-depth: 1

      - uses: anthropics/claude-code-action@v1
        with:
          anthropic_api_key: ${{ secrets.ANTHROPIC_API_KEY }}
          prompt: |
            REPO: ${{ github.repository }}
            PR NUMBER: ${{ github.event.pull_request.number }}

            Review this PR against our team checklist:

            ## Code Quality
            - [ ] Code follows our style guide
            - [ ] No commented-out code
            - [ ] Meaningful variable names
            - [ ] DRY principle followed

            ## Testing
            - [ ] Unit tests for new functions
            - [ ] Integration tests for new endpoints
            - [ ] Edge cases covered
            - [ ] Test coverage > 80%

            ## Documentation
            - [ ] README updated if needed
            - [ ] API docs updated
            - [ ] Inline comments for complex logic
            - [ ] CHANGELOG.md updated

            ## Security
            - [ ] No hardcoded credentials
            - [ ] Input validation implemented
            - [ ] Proper error handling
            - [ ] No sensitive data in logs

            For each item, check if it's satisfied and comment on any that need attention.
            Post a summary comment with checklist results.

          claude_args: |
            --allowedTools "mcp__github_inline_comment__create_inline_comment,Bash(gh pr comment:*)"
```

**Key Configuration:**

- Structured checklist in prompt
- Systematic review approach
- Team-specific criteria

**Expected Output:** Systematic review with checklist results and specific feedback.

---

## Scheduled Repository Maintenance

**When to use:** Regular automated maintenance tasks.

**Complete Example:**

```yaml
name: Weekly Maintenance
on:
  schedule:
    - cron: "0 0 * * 0" # Every Sunday at midnight
  workflow_dispatch: # Manual trigger option

jobs:
  maintenance:
    runs-on: ubuntu-latest
    permissions:
      contents: write
      issues: write
      pull-requests: write
      id-token: write
    steps:
      - uses: actions/checkout@v6
        with:
          fetch-depth: 0

      - uses: anthropics/claude-code-action@v1
        with:
          anthropic_api_key: ${{ secrets.ANTHROPIC_API_KEY }}
          prompt: |
            REPO: ${{ github.repository }}

            Perform weekly repository maintenance:

            1. Check for outdated dependencies in package.json
            2. Scan for security vulnerabilities using `npm audit`
            3. Review open issues older than 90 days
            4. Check for TODO comments in recent commits
            5. Verify README.md examples still work

            Create a single issue summarizing any findings.
            If critical security issues are found, also comment on open PRs.

          claude_args: |
            --allowedTools "Read,Bash(npm:*),Bash(gh issue:*),Bash(git:*)"
```

**Key Configuration:**

- `schedule:` for automated runs
- `workflow_dispatch:` for manual triggering
- Comprehensive tool permissions for analysis

**Expected Output:** Weekly maintenance report as GitHub issue.

---

## Issue Auto-Triage and Labeling

**When to use:** Automatically categorize and prioritize new issues.

**Complete Example:**

```yaml
name: Issue Triage
on:
  issues:
    types: [opened]

jobs:
  triage:
    runs-on: ubuntu-latest
    permissions:
      issues: write
      id-token: write
    steps:
      - uses: actions/checkout@v4
      - uses: anthropics/claude-code-action@v1
        with:
          anthropic_api_key: ${{ secrets.ANTHROPIC_API_KEY }}
          prompt: |
            REPO: ${{ github.repository }}
            ISSUE NUMBER: ${{ github.event.issue.number }}

            Read this new issue with `./scripts/gh.sh issue view`, then:
            1. Determine if it's a bug report, feature request, or question
            2. Assess priority (critical, high, medium, low)
            3. Suggest appropriate labels
            4. Check if it duplicates existing issues

            Use ./scripts/gh.sh to interact with GitHub:
            - `./scripts/gh.sh issue view [number]` to view the issue
            - `./scripts/gh.sh search issues "query"` to find similar issues
            - `./scripts/gh.sh label list` to see available labels

            Based on your analysis, add the appropriate labels using:
            `./scripts/edit-issue-labels.sh --add-label "label1" --add-label "label2"`
            (the issue number is read automatically from the workflow event)

            If it appears to be a duplicate, post a comment mentioning the original issue.

          claude_args: |
            --allowedTools "Bash(./scripts/gh.sh:*),Bash(./scripts/edit-issue-labels.sh:*)"
```

**Key Configuration:**

- Triggered on new issues
- Claude reads the issue itself. The prompt only has its number, because anyone who can open an issue controls its title and body
- Label management capabilities
- Requires `scripts/gh.sh` and `scripts/edit-issue-labels.sh` in your repo (see this repo's `scripts/` directory for examples)

**Expected Output:** Automatically labeled and categorized issues.

---

## Documentation Sync on API Changes

**When to use:** Keep docs up-to-date when API code changes.

**Complete Example:**

```yaml
name: Sync API Documentation
on:
  pull_request:
    types: [opened, synchronize]
    paths:
      - "src/api/**/*.ts"
      - "src/routes/**/*.ts"

jobs:
  doc-sync:
    runs-on: ubuntu-latest
    permissions:
      contents: write
      pull-requests: write
      id-token: write
    steps:
      - uses: actions/checkout@v6
        with:
          ref: ${{ github.event.pull_request.head.ref }}
          fetch-depth: 0

      - uses: anthropics/claude-code-action@v1
        with:
          anthropic_api_key: ${{ secrets.ANTHROPIC_API_KEY }}
          prompt: |
            REPO: ${{ github.repository }}
            PR NUMBER: ${{ github.event.pull_request.number }}

            This PR modifies API endpoints. Please:

            1. Review the API changes in src/api and src/routes
            2. Update API.md to document any new or changed endpoints
            3. Ensure OpenAPI spec is updated if needed
            4. Update example requests/responses

            Use standard REST API documentation format.
            Commit any documentation updates to this PR branch.

          claude_args: |
            --allowedTools "Read,Write,Edit,Bash(git:*)"
```

**Key Configuration:**

- Path-specific trigger
- Write permissions for doc updates
- Git tools for committing

**Expected Output:** API documentation automatically updated with code changes.

---

## Security-Focused PR Reviews

**When to use:** Deep security analysis for sensitive repositories.

**Complete Example:**

```yaml
name: Security Review
on:
  pull_request:
    types: [opened, synchronize]

jobs:
  security:
    runs-on: ubuntu-latest
    permissions:
      contents: read
      pull-requests: write
      security-events: write
      id-token: write
    steps:
      - uses: actions/checkout@v6
        with:
          fetch-depth: 1

      - uses: anthropics/claude-code-action@v1
        with:
          anthropic_api_key: ${{ secrets.ANTHROPIC_API_KEY }}
          # Optional: Add track_progress: true for visual progress tracking during security reviews
          # track_progress: true
          prompt: |
            REPO: ${{ github.repository }}
            PR NUMBER: ${{ github.event.pull_request.number }}

            Perform a comprehensive security review:

            ## OWASP Top 10 Analysis
            - SQL Injection vulnerabilities
            - Cross-Site Scripting (XSS)
            - Broken Authentication
            - Sensitive Data Exposure
            - XML External Entities (XXE)
            - Broken Access Control
            - Security Misconfiguration
            - Cross-Site Request Forgery (CSRF)
            - Using Components with Known Vulnerabilities
            - Insufficient Logging & Monitoring

            ## Additional Security Checks
            - Hardcoded secrets or credentials
            - Insecure cryptographic practices
            - Unsafe deserialization
            - Server-Side Request Forgery (SSRF)
            - Race conditions or TOCTOU issues

            Rate severity as: CRITICAL, HIGH, MEDIUM, LOW, or NONE.
            Post detailed findings with recommendations.

          claude_args: |
            --allowedTools "mcp__github_inline_comment__create_inline_comment,Bash(gh pr comment:*),Bash(gh pr diff:*)"
```

**Key Configuration:**

- Security-focused prompt structure
- OWASP alignment
- Severity rating system

**Expected Output:** Detailed security analysis with prioritized findings.

---

## Tips for All Solutions

### Always Include GitHub Context

```yaml
prompt: |
  REPO: ${{ github.repository }}
  PR NUMBER: ${{ github.event.pull_request.number }}
  [Your specific instructions]
```

### Common Tool Permissions

- **PR Comments**: `Bash(gh pr comment:*)`
- **Inline Comments**: `mcp__github_inline_comment__create_inline_comment` — pass `confirmed: true` to post immediately. When omitted, the comment is buffered and classified after the session ends (real review comments post, test/probe comments are filtered). If the run is cancelled, times out or crashes first, buffered comments are not posted. This prevents subagent test comments from reaching PRs. With a custom `ANTHROPIC_BASE_URL`, buffered comments are posted without being classified. To disable classification entirely, set `classify_inline_comments: 'false'` on the action.
- **File Operations**: `Read,Write,Edit`
- **Git Operations**: `Bash(git:*)`

### Best Practices

- Be specific in your prompts
- Include expected output format
- Set clear success criteria
- Provide context about the repository
- Use inline comments for code-specific feedback
